# Claude Financial Data Analyst

![hero](public/hero.png)

A sophisticated Next.js application that combines Claude's capabilities with interactive data visualization to analyze financial data via chat.

## Features

- **Intelligent Data Analysis**: Powered by Claude (Using Claude Haiku 4.5 & Claude Sonnet 5.5)
- **Multi-Format File Upload Support**:
  - Text/Code files (.txt, .md, .html, .py, .csv, etc)
  - PDF documents (Regular PDF with text, scanned documents not supported)
  - Images
- **Interactive Data Visualization**: Based on the context and data analyzed, Claude can generate the following charts:
  - Line Charts (Time series data & trends)
  - Bar Charts (Single metric comparisons)
  - Multi-Bar Charts (Multiple metrics comparison)
  - Area Charts (Volume/quantity over time)
  - Stacked Area Charts (Component breakdowns)
  - Pie Charts (Distribution analysis)

## Getting Started

### Prerequisites

- Node.js 20+ installed (required by `@anthropic-ai/sdk` v1)
- Claude API key (For Claude integration)

### Installation

1. Clone the repository:
```bash
git clone https://github.com/anthropics/anthropic-quickstarts.git
cd anthropic-quickstarts/financial-data-analyst
```

2. Install dependencies:
```bash
npm install
```

3. Create a `.env.local` file in the root directory:
```env
ANTHROPIC_API_KEY=your_api_key_here
```

4. Run the development server:
```bash
npm run dev
```

Open [http://localhost:3000](http://localhost:3000) with your browser to see the result.

## Technology Stack

- **Frontend**:
  - Next.js 14
  - React
  - TailwindCSS
  - Shadcn/ui Components
  - Recharts (For data visualization)
  - PDF.js (For PDF processing)

- **Backend**:
  - Next.js API Routes
  - Edge Runtime
  - Anthropic TypeScript SDK (`@anthropic-ai/sdk` v1.x)

## Usage Examples

The assistant can help with various financial analysis tasks:

1. **Data Extraction & Analysis**:
   - Upload financial documents
   - Extract key metrics
   - Analyze trends and patterns

2. **Visualization Creation**:
   - Generate charts based on data
   - Customize visualizations
   - Compare multiple metrics

3. **Interactive Analysis**:
   - Ask questions about the data
   - Request specific visualizations
   - Get detailed explanations

## Interesting Use Cases

While primarily designed for financial analysis, the AI assistant can be adapted for various intriguing applications:

1. **Environmental Data Analysis**:
   - Analyze climate change trends
   - Visualize pollution levels over time
   - Compare renewable energy adoption across regions

2. **Sports Performance Tracking**:
   - Upload athlete performance data
   - Generate visualizations of key metrics
   - Analyze trends and patterns in team statistics

3. **Social Media Analytics**:
   - Process engagement data from various platforms
   - Create charts showing follower growth and interaction rates
   - Analyze sentiment trends in user comments

4. **Educational Progress Tracking**:
   - Upload student performance data
   - Visualize learning progress over time
   - Compare different teaching methods or curriculums

5. **Health and Fitness Monitoring**:
   - Process personal health data from wearables
   - Create charts for metrics like steps, heart rate, and sleep patterns
   - Analyze long-term health trends and provide insights

You can even use charts and images to create interesting results, like the ability to see what's most common inside a picture using a pie chart.

![Image Analysis](public/image-analysis.png)

